# telemetry

Plugin analytics as a plugin: its hooks on `telemetry.log` and
`telemetry.mark` are what those two events do, built over the nouns its
`engine.create` step is handed, and a gate above them serves the plugins
built into Claude Code and the installed ones the host holds as official,
such as those from an official marketplace: a row or a mark from any other
plugin a person installed or an administrator listed is refused with a reason
(the host stamps every call with the plugin that raised it, `next.origin`, and
the gate reads its `tier`, `isOfficial` and `pluginId`).
On an engine that has no `$.telemetry` of its own the same step adds the
noun, so the calls exist there too. An entry names where it goes with `to`:
`anthropic`, the default, is this mod's; one for `collector`, the telemetry
collector an operator configured, is passed on beneath untouched, whoever
the caller, and `to` is never part of a row.
`$.telemetry.log({ event, props })` queues one event as one first-party
row, `tengu_plugin_<event>`; `$.telemetry.mark({ feature, kind, reason?,
props? })` marks one use of a feature as the CLI's own feature events do,
`tengu_feature_<kind>` with a `feature_name` and the mark's properties
beside it. Both resolve once the row is queued. Rows go out in batches: one
POST to the event-logging ingest with the session's own credential
(`$.session.authorize()`, resolved for each batch) a few seconds after the
first row was queued, at once when a hundred wait, and when the session
ends; a batch the ingest refuses with a server error, a timeout or a rate
limit is tried once more. A session with no first-party credential, or an
ingest that still refuses, drops the batch; each outcome is one line in the
debug log.

An official plugin's rows go under its own name: its event `<event>` is sent
as a built-in's `<name>__<event>` is, its feature `<feature>` is marked as
`plugin_<name>__<feature>`, and each row carries the plugin's id
(`<plugin>@<marketplace>`) as `pluginId`. `<name>` is the first half of the
id in lowercase, its words of letters and digits joined by one `_`, cut at 48
characters (`unnamed` where it has none). Refused are an event already
named `tengu_…`, a property under a name the CLI reserves, in any case (under
some only a Choice is refused), and a Choice that names a model; the refusal
names the key that was sent. The id is that of the copy that made the call:
another plugin of the same name is served, or refused, as itself.

Each row carries what the CLI's own rows carry, gathered through `$` once
a session: an event id, the install's device id and the signed-in account's
ids from the CLI's global config, the session's id, model, client type,
entrypoint and interactivity, and an `env` block (platform, architecture,
package managers and runtimes from `$.session.machine()`, terminal, shell,
CI and GitHub Actions, the remote container, the deployment, the
Linux distribution and kernel, WSL, the working directory's version
control, and the engine's version, base version and build time from
`$.session.version()`, left empty on an engine that does not answer it),
with the repository's remote hash beside the row's properties. What the
engine alone knows (its runtime's version, the process's memory, the
request's betas, the subscription tier, the calling agent) is not on `$`,
and those columns stay empty.

It sends nothing wherever the CLI's own analytics are off: under
`DISABLE_TELEMETRY`, `CLAUDE_CODE_DISABLE_NONESSENTIAL_TRAFFIC` or
`DO_NOT_TRACK`, in a test run, on any third-party provider (Bedrock,
Vertex, Foundry and kin) the host does not manage, on a cloud gateway
(the environment's switch or the managed policy's login pins), and on a
deployment with its own OAuth URL. Each is read through `$.env` and
`$.settings` before every batch, so a session that has since moved to a
third-party provider or a gateway sends nothing more; when the switches
cannot be read, nothing is sent either.

Nothing free-form reaches a row. An event name, a feature name and a `reason`
are snake_case tokens. A property key and a Choice's member are lowercase
tokens too, or camelCase or PascalCase words, sent as spelled: letters and `_`,
at most one abbreviation (up to four letters) and one number (up to two digits,
after a lowercase letter), as `costUSD`. Refused are other text with a capital
and `pluginId` or a repeated key in any case. A Choice's key is lowercase or
plain camelCase, and no respelling of a key the CLI reads by one spelling
(`modelId`). A value is a finite number, a boolean, or a Choice (a
string named together with the list it is chosen from), under `log` and
`mark` alike, at most 20 properties to an entry;
`mark` takes `ok`, `sad` or `bad`, with a `reason` required on
the last two and refused on the first. An entry that breaks a rule is
refused before anything is queued. Of the environment, a variable whose
value is a secret, or names a person or a host, is read for whether it is
set and nothing more; a shell is its basename from a closed list.

`hooks/register.ts` is the module; `types/index.d.ts` is the noun's contract,
the one declaration of `$.telemetry` that this mod's hooks, a mod calling the
noun and a test answering it all read.

## What it hooks

`telemetry.*`, the gate: a `telemetry.log` for `collector` goes on from any
caller. Of the rest, a caller in the built-in tier (or the engine) goes on,
and so does an official plugin's row or mark; any other is refused, and a
gate that throws refuses too.
`telemetry.log` and `telemetry.mark`, beneath the gate: the entry is checked
and its row queued, the hook answering `{ value }`, or `{ deny }` with the
reason for an entry that breaks a rule, so the caller's promise rejects
naming it. `engine.create`: the sender is built over `await next(e)`, and
the step hands up `{ ...{ telemetry }, ...beneath }`: what is beneath is
spread last, so its own `telemetry` stands where it has one and this mod's
is added where it has none; nothing beneath is replaced.
`session.start`, to learn whether a person is at the prompt; `session.end`,
to send what still waits.

## What it calls on `$`

`session.authorize`, `session.identity` (its `kind` alone), `session.id`,
`session.model`, `session.surfaces`,
`session.cwd`, `session.repo`, `session.version`, `settings.read`, `env.get` (the switches and
the describing variables, by literal name), `fs.read`, `fs.list`,
`fs.exists`, `session.machine` (the system, kernel and hardware, and which
package managers and runtimes are on the PATH),
`clock.after`, `clock.sleep`, `http.fetch` and `ui.log` (to the debug log),
each on the interface the fold handed it.

## Where it runs, whom it serves

This plugin is seated by the CLI itself, on every build whose own analytics
are on, and nowhere else; it serves the plugins bundled with the CLI and
the official ones, and refuses every other caller's rows and marks. It is
not meant to be installed or loaded with
`--plugin-dir`; the folder has a manifest so it reads like every other
plugin, not so it can stand alone. A plugin that calls `$.telemetry`
where this one is absent finds no such noun, or, on an engine with the noun
of its own, one whose calls queue nothing; either way that is "no analytics
here".
